# Modifications to Microsoft Playwright Source

This file tracks all modifications made to files derived from or inspired by Microsoft Playwright source code.

## Modified Files

### browser_use_demo/browser_tool_utils/browser_dom_script.js
- **Date Modified**: 9/23/25
- **Original Source**: https://github.com/microsoft/playwright/blob/main/packages/injected/src/ariaSnapshot.ts
- **Nature of Changes**: Adapted Playwright's accessibility tree generation for use with browser tools API. Implemented accessibility tree extraction with element reference tracking, visibility filtering, and YAML-formatted output.

### browser_use_demo/browser_tool_utils/browser_element_script.js
- **Date Modified**: 9/23/25
- **Original Source**: Microsoft Playwright element interaction patterns
- **Nature of Changes**: Implemented element finding and interaction logic inspired by Playwright's approach to reliable element targeting and coordinate calculation.

### browser_use_demo/tools/browser.py
- **Date Modified**: 9/23/25
- **Original Source**: Microsoft Playwright click emulation implementation
- **Nature of Changes**: Click emulation methods developed with reference to Playwright source code during debugging to ensure reliable mouse interactions.
- **Date Modified**: 10/6/25
- **Nature of Changes**:
  - Fixed incorrect path to browser_tool_utils directory. Changed from `Path(__file__).parent / "browser_tool_utils"` to `Path(__file__).parent.parent / "browser_tool_utils"` to correctly locate JavaScript utility files.
  - Fixed missing `cdp_url` attribute initialization in `__init__` method to prevent AttributeError in cleanup method.
  - Fixed incorrect import path for browser_key_map. Changed from `.browser_tool_utils.browser_key_map` to `..browser_tool_utils.browser_key_map` to correctly import the KEY_MAP.
- **Date Modified**: 10/14/25
- **Nature of Changes**:
  - Enhanced `_scroll` and `_scroll_to` methods to return screenshots after scrolling actions. Added 0.5s stabilization delay before taking screenshots to show the new viewport content. This provides visual feedback to the model after scroll actions, consistent with the navigate action behavior.
- **Date Modified**: 12/19/25
- **Nature of Changes**:
  - Added `hover` action to move mouse cursor without clicking using Playwright's `mouse.move()` API. Useful for revealing tooltips, dropdown menus, or triggering hover states.
  - Added `execute_js` action to execute JavaScript code in page context using Playwright's `page.evaluate()` API. Returns the result of the last expression.
- **Date Modified**: 1/18/26
- **Nature of Changes**:
  - Added clarifying comment in the `options` property explaining that this implementation uses fixed 1920x1080 dimensions with empirical coordinate correction, and directing users to the "Handle coordinate scaling" section in the computer use documentation for the recommended client-side downscaling approach.
- **Date Modified**: 9/29/26
- **Nature of Changes**:
  - Removed the `temperature` argument from the `find` action's `messages.create()` call. The `anthropic` SDK 1.0 and later no longer accepts it, and the resulting `TypeError` was swallowed, so `find` always fell back to plain text search.
  - Moved the `find` action's model from the retired `claude-3-5-sonnet-20241022`, which returns 404, to `claude-sonnet-5-5`. That error was swallowed the same way.
